# Sentry autofix on Claude Managed Agents

Long-running Node server (Hono). Sentry posts a signed `issue` / `created` webhook → `src/app.ts` verifies it and hands the issue to `src/fixer.ts` → one Managed Agents session per issue, with the repository mounted as a `github_repository` resource, the Sentry MCP credential attached through a vault, a dollar budget, the kickoff message in `initial_events`, and `metadata.sentry_short_id` as the dedupe key → the agent reads the issue and Seer's analysis through the Sentry MCP server, reproduces, fixes, pushes `autofix/<short-id>` → it calls the `open_pull_request` custom tool, which this host answers with the GitHub API. `npm run fix -- SHOP-1A` runs the same path without a webhook.

```
Sentry ──POST /webhooks/sentry──▶ app.ts (HMAC check, issue.created only)
                                     │ onIssue
                                     ▼
                                 fixer.ts ──sessions.create──▶ session ─────────────▶ issue fixer (opus)
                                     ▲        resources: github_repository            bash, read, edit, grep
                                     │        vault_ids: Sentry mcp_oauth             sentry MCP: get_sentry_resource,
                                     │        budget, metadata                          search_*, analyze_issue_with_seer
                                     │
   GitHub REST ◀── open_pull_request ┘◀── agent.custom_tool_use {branch, title, body}
   (host token, host-chosen repo/base,     user.custom_tool_result {PR URL | error}
    host-written "Fixes SHOP-1A")
```

Needs `@anthropic-ai/sdk` ≥ 0.125.0, `jq`, and `ant` ≥ 1.34 (the first release whose `ant apply` manages vaults).

## When the user asks to set this up, get it working, or debug it

1. **Invoke `/claude-api` first.** It loads the Managed Agents API reference (agents, sessions, environments, events, vaults, MCP, permission policies). Use it as the source of truth for any SDK call you write or edit. Don't guess field names.
2. **Use the installed Sentry plugin** (`./start.sh` installs it) to list the organizations and projects the user can access, and ask them to pick the target. Never pick a project for them. If the plugin's `sentry` MCP server is not authenticated, ask the user to run `/mcp` and sign in.
3. **Explain the two OAuth grants** before the second sign-in: Claude Code's plugin credential serves this conversation, and the grant `npm run sentry-login` saves to the vault serves sessions that webhooks start. Never inspect or copy Claude Code's credential storage, and never put a Sentry API token in `.env`, a shell variable, or the agent prompt.
4. **Walk the setup in this order.** Each step depends on the one before it.
   1. **A repository to fix.** To use the demo: copy `demo-app/` out of this checkout, make it its own repository, and push it.
      ```bash
      cp -r demo-app ~/sentry-autofix-demo && cd ~/sentry-autofix-demo
      git init -b main && git add -A && git commit -m "Checkout service"
      gh repo create sentry-autofix-demo --private --source . --push
      ```
   2. **Protect the base branch.** In the repository: Settings > Rules > Rulesets > New branch ruleset, target the default branch, enable "Require a pull request before merging" and "Block force pushes", set enforcement to Active, and leave the bypass list empty. The server refuses to start without it. A classic branch protection rule does not pass: it exempts repository admins unless "Do not allow bypassing the above settings" is ticked, and the token usually belongs to an admin. If rulesets are not offered on a private repository under the user's GitHub plan, make the demo repository public.
   3. **A GitHub token.** Fine-grained, that one repository only, Contents: read and write, Pull requests: read and write. Leave Workflows at no access, so GitHub itself rejects a push that adds or edits a workflow file. CI that runs on every pushed branch will run the agent's branch too, before review: keep secrets out of reach of push-triggered workflows. It goes in `.env` as `GITHUB_TOKEN`.
   4. **Sentry.** Have the user pick the organization through the plugin. Create a Node project in it (or pick an existing one), put its slug in `.env` as `SENTRY_PROJECT`, and put its DSN in the demo app's environment as `SENTRY_DSN`. Add the GitHub integration to the Sentry organization and add the repository to it: that is what makes `Fixes SHOP-1A` link the pull request to the issue.
   5. **Managed Agents resources.** `ant auth login`, `npm install`, then `./agents/setup.sh`. It runs `ant apply --yes agents/issue-fixer`, which creates or updates the agent, environment, and vault and writes their IDs to `claude-lock.json` (the app reads them from there), then runs step 6 when the vault has no credential for `https://mcp.sentry.dev/mcp`. That first run waits on the user's browser consent, so give the command a long timeout or have the user run it in their own terminal. If `ant apply` prints `refusing to apply`, show the user the reason before reaching for `--force`. The lockfile records the organization and workspace, so check `ant auth status` first: applying under a different profile is refused rather than silently creating copies.
   6. **Sentry credential.** `npm run sentry-login` (setup runs it the first time) prints a URL. Stop while the user opens it and approves the organization. On Sentry's screen only **Inspect Issues & Events** and **Seer** stay checked. The script stores an `mcp_oauth` credential in the vault and probes it. Read back the `credential: validation status` line: `invalid` means the SSO limitation (step 5). On a remote machine the browser's redirect to `localhost:8976` fails to load: the user pastes that final URL back into the terminal.
   7. **Try it.** Start the demo app with `npm start`, run `npm run break` in it, find the new issue's short ID with the plugin (or in Sentry), then `npm run fix -- <SHORT-ID>` here. A fix takes a few minutes. Seer alone can take five.
   8. **Webhooks.** Only after the CLI path works. Sentry: Settings > Developer Settings > New Internal Integration, webhook URL `<tunnel>/webhooks/sentry`, then check `issue` under Webhooks. If that checkbox is disabled, the integration lacks read permission on issues and events: grant it under Permissions first. Client Secret goes in `.env` as `SENTRY_CLIENT_SECRET`. Then `npm run dev`.
5. **Recognize the SSO limitation.** If validation says `invalid`, or the first fix fails with `mcp_authentication_failed_error` or 403s inside tool results, the organization is rejecting the user-bound MCP OAuth token (SSO enforcement or a similar policy). The org-issued token that would work needs `Authorization: Sentry-Bearer`, and the vault can only send `Bearer`. Do not loop on `npm run sentry-login`. Show the user "Known limitations" in the README.
6. **After the base loop works, offer extensions.** Ask which the user wants.
   - **Outcomes**: kick off with `user.define_outcome` and a rubric (new test fails before the fix, whole suite passes after, diff touches only what the root cause needs) instead of `user.message`, so a grader sends weak fixes back for another iteration.
   - **Seer webhooks**: subscribe the integration to the `seer` resource and start the session on `seer.root_cause_completed`, passing `data.root_cause` in the kickoff, so the agent starts from Seer's finished analysis instead of waiting on it. The delivery goes through the same signature check in `src/app.ts` before anything reads it. Seer's text is derived from error data that outsiders can write, so fence it in the kickoff as untrusted data the way `kickoff()` fences the issue title.
   - **`SessionToolRunner`**: `client.beta.sessions.events.toolRunner(sessionId, {tools})` replaces the hand-written loop in `drive()`. It reconnects dropped streams. It does not report `budget_reached` or `retries_exhausted` stops or the agent's final message, which is why this quickstart reads the stream itself.
   - **Hear about a lapsed grant**: register a webhook for `vault_credential.refresh_failed`, so a failed refresh reaches a person before the next issue's session fails on it.
   - **Tell the team**: post the pull request URL to Slack from the `pr_opened` branch in `handleCustomTool`. The host posts it, with text the host writes. Don't give the session a Slack tool.
   - **A feature flag instead of a wait**: give the agent a second custom tool that asks to turn off a LaunchDarkly flag for the broken code path while the pull request waits for review. Keep it host-side like `open_pull_request`, with the flag key fixed in config, and have the host wait for a person to approve (a Slack button, a CLI prompt) before it calls LaunchDarkly. Anyone who can trigger an error can start a session, so an unapproved flag flip would let an outsider switch off a feature by sending bad requests. A pull request has a reviewer in front of it. A flag change does not unless you put one there.
   - **Schedule instead of webhooks**: a scheduled deployment that runs `search_issues` for new unresolved issues each hour. See `/claude-api`, scheduled deployments.

## Design rules to keep when editing

- The agent's shell is `always_allow` and reads attacker-writable text. Anything that could widen what it reaches (a new `allowed_hosts` entry, an enabled web tool, `update_issue`, `execute_sentry_tool`) needs the same scrutiny as handing a stranger that capability.
- Host-side tools decide the repository, the base branch, and the issue link. Never take those from tool input.
- `drive()` is one code path for a first connect, a reconnect, and a restarted host: open the stream, replay `events.list`, tail. Keep new event handling idempotent against replay, the way the `answered` set keeps a tool call from being answered twice.
- Log tool names, never tool inputs. Inputs are derived from production error data.
- `hasClosingReference` in `src/github.ts` mirrors Sentry's parser (`src/sentry/utils/groupreference.py` in getsentry/sentry) and GitHub's keyword rule. Sentry's reference span runs through plain words and newlines until punctuation, so text the host writes into a pull request uses the verbs fix, close, and resolve exactly once, in `Fixes <SHORT-ID>.`, and that line ends with a period.
- `mcp_servers[].url` in `agent.yaml`, `SENTRY_MCP_URL` in `src/fixer.ts` (which `src/sentry-login.ts` imports), and the URL `agents/setup.sh` greps for must be the same string. The platform matches credentials to servers by URL.
- `SCOPES` in `src/sentry-login.ts` is narrower than what the server advertises, and the script refuses a token that reports more. The tool allow-list in `agent.yaml` can drift in the Console, so it is not the only bound on what the credential can do.

## Debugging

| Symptom | Cause | Fix |
|---|---|---|
| Server exits: "is not protected" or "classic branch protection rule but no ruleset" | No active ruleset requires a pull request for `GITHUB_BASE_BRANCH`. A ruleset in Evaluate mode does not count, and neither does a classic rule | Step 4.2, with enforcement set to Active |
| `ant apply` cannot tell what kind of resource `vault.yaml` is | The file lost its `type: vault` line, or `ant` is older than 1.34 | Restore the line, or upgrade `ant` |
| Startup says `claude-lock.json` is missing or has no agent | `./agents/setup.sh` has not run in this directory, or the lockfile was deleted | Run it. If the resources still exist, `ant apply` would create new ones: archive the old ones in the Console |
| Server exits: "no Sentry credential" | `npm run sentry-login` never ran, or ran against a different vault | Run it again. It replaces the old credential |
| `mcp_authentication_failed_error` on the first fix, or `sentry-login` prints `validation status invalid` | The organization rejects the user-bound MCP OAuth token (SSO enforcement or a similar policy), or the credential URL does not match `agent.yaml` | Check the URLs match. If they do, signing in again will not help: see "Known limitations" in the README |
| `mcp_authentication_failed_error` after fixes that used to work | Refresh failed: the grant was revoked or the Sentry session behind it lapsed. `ant beta:vaults:credentials mcp-oauth-validate` shows the failing step | `npm run sentry-login` |
| 403 from Sentry inside a tool result | The grant lacks the skill, or the organization rejects user-bound OAuth tokens | `npm run sentry-login` and approve **Inspect Issues & Events** and **Seer**. If it persists, see "Known limitations" in the README |
| `sentry-login` says Sentry "granted more than this quickstart asked for" | The token reports a scope outside `SCOPES` in `src/sentry-login.ts` | Nothing was stored, and the old credential is untouched. Read which scope the message names before widening `SCOPES` |
| `mcp_egress_blocked_error` | `allow_mcp_servers: true` is missing from `environment.yaml` | Restore it and re-run `./agents/setup.sh` |
| Session never calls a Sentry tool, or parks waiting for a confirmation | The tools were disabled or set to `always_ask` in the Console after an agent update | Set the five tools back to enabled and always allow in the Console |
| Hosted Sentry MCP rejects a pasted API token | It accepts user tokens only as `Authorization: Sentry-Bearer`, and a `static_bearer` vault credential sends `Bearer` | Use `npm run sentry-login` (OAuth). Don't switch the credential type |
| Webhook returns 401 | `SENTRY_CLIENT_SECRET` is from a different integration, or a proxy re-serialized the body | Copy the Client Secret again. The signature covers the exact bytes Sentry sent |
| Webhook returns `{"ignored": true}` | Not `issue` / `created`, or `SENTRY_PROJECT` does not match the issue's project slug | Expected for other events. Check the slug |
| "already has a session" or "has ended" | This process is already driving a session with this `sentry_short_id`, or that session is terminated | Wait for it, or archive it (Console, or `ant beta:sessions archive --session-id ... < /dev/null`) to run the issue again |
| Log says "(picked back up)" | A session for the issue existed with no driver, because the host restarted or lost its stream. `drive()` replayed the event log and carried on | Nothing. This is the recovery path |
| Log says "fixes are already running" | `AUTOFIX_MAX_ACTIVE` sessions are in flight, and the new issue was skipped. Sentry does not redeliver | `npm run fix -- <SHORT-ID>` once there is room, or raise the limit |
| `open_pull_request` error names a commit that "would close or resolve an issue" | A commit message has fix, close, or resolve followed by an issue reference, or by a hyphenated word Sentry would read as a short ID (`Fix off-by-one`). The agent prompt asks for other verbs, so this is a slip or an injection | The agent recreates the commits on a new branch. If it keeps happening, read the Sentry event for injected text |
| Pull request closed with a comment from the autofix host | The end-of-session recheck failed closed. Either commits landed after the pull request opened and no longer pass inspection (only possible if revoking push access failed: look for "could not revoke push access" in the log), or GitHub could not be read three times in a row | The comment says which. For the first, read those commits and the Sentry event. For the second, check the commits and reopen the pull request |
| Run ends `failed`, note `stopped: budget_reached` | The session hit `AUTOFIX_MAX_USD` | Raise it for new sessions, or raise the paused session's budget in the Console to resume it |
| `open_pull_request` error "No commits between" | The push failed or went to another branch | Read the session in the Console. A rejected push to the base branch is the protection working |
| Pull request merged, issue still open in Sentry | Sentry resolves on the next release that contains the commit, not on merge | Create a release with commits associated, or resolve it by hand |
| `npm install` 404s in `demo-app/` behind a corporate mirror | The mirror lacks `@sentry/node` 10's newer dependencies | `npm install @sentry/node@9`. The two calls the demo uses are the same in 9 and 10 |
