# Sentry × Claude Managed Agents: fix production errors with a pull request

A new error lands in [Sentry](https://sentry.io/). A [Managed Agents](https://platform.claude.com/docs/en/managed-agents/overview) session reads the stack trace and [Seer](https://docs.sentry.io/product/ai-in-sentry/seer/)'s root cause analysis through the [Sentry MCP server](https://mcp.sentry.dev/), reproduces the bug with a failing test in a clone of your repository, fixes it, and opens a pull request that says `Fixes SHOP-1A`. You review and merge. Sentry resolves the issue when a release contains the merge commit.

The host is about 600 lines of TypeScript: a webhook route, one `sessions.create` per issue, a loop that answers the agent's one custom tool, and a Sentry OAuth login helper. It stores nothing. A session's metadata says which issue it is for and its event log says how far the fix got. Webhook retries don't start a second fix, and a host that restarted mid-fix picks the session back up the next time the issue is delivered or you run `npm run fix` for it.

`demo-app/` is a small Express checkout service with a real bug to try it on: any cart without a coupon code returns a 500.

## Quickstart

Needs:

- [Claude Code](https://docs.claude.com/en/docs/claude-code), for the guided setup
- Node 22.9 or later
- The [`ant` CLI](https://platform.claude.com/docs/en/cli-sdks-libraries/cli/quickstart) 1.34 or later (`brew install anthropics/tap/ant`), `jq`, and Anthropic auth: `ant auth login` once, or an API key from [platform.claude.com](https://platform.claude.com/)
- A Sentry organization. Seer is a paid add-on. Without it the agent works from the stack trace alone and says so in the pull request.
- A GitHub repository whose default branch has a [ruleset](https://docs.github.com/en/repositories/configuring-branches-and-merges-in-your-repository/managing-rulesets/about-rulesets) that requires a pull request, and a [fine-grained token](https://github.com/settings/personal-access-tokens) for that one repository with Contents and Pull requests set to read and write. Leave its Workflows permission off

```bash
cd managed-agents/sentry-autofix
./start.sh
```

`start.sh` installs or updates [Sentry's Agent Plugin for Claude Code](https://docs.sentry.io/ai/agent-plugin/) at project scope (`.claude/settings.json` records it), then starts Claude with the walkthrough in [`CLAUDE.md`](CLAUDE.md). The plugin gives the setup conversation an authenticated Sentry MCP connection. Claude lists your organizations and projects for you to choose from, and later finds the demo issue's short ID.

You authorize Sentry twice, because two clients hold separate credentials:

1. **The plugin.** If Claude reports the plugin's `sentry` server as unauthenticated, run `/mcp` inside Claude Code and sign in. Claude Code owns that OAuth session and doesn't share it.
2. **The vault.** Sessions that a webhook starts need their own credential. `./agents/setup.sh` runs `npm run sentry-login`, which prints a URL, obtains a grant with PKCE, and writes the access and refresh tokens to an Anthropic vault. No Sentry token goes into `.env`, a command-line argument, or the agent prompt.

On Sentry's approval screen for the second one, leave only **Inspect Issues & Events** and **Seer** checked. `sentry-login` requests three of the five scopes the server offers (`org:read`, `project:write`, `event:write`) and refuses to store a token that reports a scope outside them. The agent separately allowlists five MCP tools: `get_sentry_resource`, `find_organizations`, `search_issues`, `search_events`, and `analyze_issue_with_seer`.

### By hand

```bash
ant auth login            # or put ANTHROPIC_API_KEY in .env (cp .env.example .env)
npm install
./agents/setup.sh         # `ant apply` creates the agent, environment, and vault, then `npm run sentry-login` stores the OAuth credential
$EDITOR .env              # GITHUB_REPO_URL, GITHUB_TOKEN, SENTRY_CLIENT_SECRET
npm run fix -- SHOP-1A    # fix one issue by its Sentry short ID, no webhook needed
npm run dev               # or listen on http://localhost:3000/webhooks/sentry for new issues
```

For webhooks, [create an internal integration](https://docs.sentry.io/integrations/integration-platform/) in Sentry (Settings > Developer Settings), subscribe it to the `issue` resource, and set its webhook URL to a tunnel that points at port 3000. Sentry [signs each delivery](https://docs.sentry.io/integrations/integration-platform/webhooks/) with the integration's Client Secret, so copy that to `SENTRY_CLIENT_SECRET`. [`CLAUDE.md`](CLAUDE.md) has the full walkthrough, including publishing `demo-app/` to a repository of your own and connecting it to Sentry.

To change the agent (model, prompt, tools), edit [`agents/issue-fixer/agent.yaml`](agents/issue-fixer/agent.yaml) and re-run `./agents/setup.sh`. [`ant apply`](https://platform.claude.com/docs/en/cli-sdks-libraries/cli/apply) updates what changed and records the IDs in `claude-lock.json`, which the app reads. A re-run keeps the Sentry credential the vault already has. The lockfile is ignored here because its IDs belong to your organization. In your own project, commit it so teammates and CI update the same resources.

## The pull request is the checkpoint

Nobody watches a session that a webhook started at 3am, so the agent's shell runs without per-command approval. The sandbox also reads error text that anyone who can send your service a request can write. Four things bound what an injected instruction could do:

- **A ruleset on the base branch.** The sandbox can push, so the server checks at startup that an active ruleset requires a pull request for `GITHUB_BASE_BRANCH`, and exits if none does. Without it, `git push origin HEAD:main` would skip your review, and Sentry would resolve the issue on the next release. A classic branch protection rule is not accepted: it exempts repository admins by default, and your token is usually an admin's.
- **The host opens the pull request.** `open_pull_request` is a custom tool that this server answers with its own GitHub token. The repository, the base branch, and the `Fixes` line come from the server's config and the webhook. The host checks the agent's text the way Sentry's and GitHub's own parsers read it. A title or body that would close another issue (`Closes #12`, or `Fix the crash` with `BILLING-7` a few words later) is defused, and a branch whose commit messages would do it is refused. So is a branch that changes anything under `.github/`: a workflow file added on a pushed branch can run in GitHub Actions before anyone reviews it. Once the pull request is open the host replaces the session's repository token, so the session can't push again. As a backstop it inspects the branch once more when the session ends and closes the pull request if later commits would not pass or the branch can't be read.
- **Credentials stay outside the sandbox.** The GitHub token is injected by a git proxy and the Sentry tokens by the MCP proxy. Code in the session can use both and read neither.
- **No route out.** The environment denies egress except GitHub, package registries, and the Sentry MCP server. The web tools are off. Of Sentry's tools, only the ones that read (plus Seer) are enabled, so the agent can't resolve or reassign issues itself.

Each session also has a hard spend cap (`AUTOFIX_MAX_USD`, default $10 at list prices). A session that reaches it pauses. `AUTOFIX_MAX_ACTIVE` (default 3) limits how many fixes run at once, so a burst of new issues is logged and skipped instead of multiplying that cap.

## Credential lifecycle and re-authentication

Anthropic refreshes the Sentry token for you. You sign in again only when the refresh fails.

The vault credential holds the Sentry MCP server's access token and refresh token. Before a session connects, Anthropic checks the access token. If it has expired, Anthropic exchanges the refresh token at the token endpoint recorded in the credential.

That exchange stops working when someone revokes the grant in Sentry, the Sentry session behind it lapses, or Sentry rejects the refresh token. The next session then fails with `mcp_authentication_failed_error`, and any webhook you have registered receives `vault_credential.refresh_failed`. `npm run sentry-login` archives the old credential and stores a new one:

```bash
npm run sentry-login
```

To check the credential at any time (the vault ID is in `claude-lock.json` under `./agents/issue-fixer/vault.yaml`):

```bash
ant beta:vaults:credentials list --vault-id <vault-id>      # find the credential ID
ant beta:vaults:credentials mcp-oauth-validate \
  --vault-id <vault-id> --credential-id <credential-id>
# status: valid | invalid | unknown, with the failing refresh or MCP step
```

`sentry-login` runs the same probe right after it stores the credential and prints `credential: validation status <status>`.

## Known limitations

### Organizations that enforce SSO or reject user-bound OAuth tokens

This quickstart can't read issues from an organization that rejects user-bound OAuth tokens, and signing in again doesn't help.

The vault presents every MCP credential, `mcp_oauth` and `static_bearer` alike, as `Authorization: Bearer <token>`. Neither type has a field for a different scheme. On Sentry's hosted MCP server, `Bearer` means a token minted by the server's own OAuth flow. That token is bound to the user who approved it and inherits that user's standing in the organization: SSO link, 2FA, membership. Organizations with enforced SSO or similar identity policies can reject such tokens on every API call.

Consent completes and the credential saves. The failure shows up later as one of:

- an `invalid` status from the probe `sentry-login` runs
- `mcp_authentication_failed_error` on the session
- 403 from Sentry inside the MCP tool results

Those organizations expect unattended automation to use an organization-issued token (an org auth token or an internal integration token), which isn't tied to a user's session. The hosted MCP server accepts those only as `Authorization: Sentry-Bearer <token>`. That scheme is a fixed property of `mcp.sentry.dev`, not something an organization configures, and the vault can't send it. The [Sentry triage quickstart](../sentry#known-limitations) has the same limitation and records the test that showed it.

The plugin in Claude Code is unaffected, because Claude Code holds that OAuth session itself. Sentry's REST API does accept `Bearer` for org auth tokens, so an agent can reach it from the sandbox with an `environment_variable` vault credential instead of MCP, once `sentry.io` is in the environment's `allowed_hosts`. That agent has no MCP tools, so no Seer. An earlier revision of the triage quickstart shows that pattern: `git show 97c825e:managed-agents/sentry/README.md`.

### MCP tool permissions after agent updates

A tool permission that drifts to `always_ask` parks the session, because nobody is there to answer, and no pull request opens. After `ant apply` publishes a new agent version, check in the Managed Agents Console that the five Sentry MCP tools are still enabled with **always allow** and that the rest remain disabled.

## Before you deploy

`GET /` lists the fixes this process has started, including the agent's summary of each, and has no auth. The server binds loopback by default for that reason. Expose only `/webhooks/sentry` through your tunnel or proxy, and keep `HOST` on `127.0.0.1` unless you put auth in front of the rest.

## Files

| | |
|---|---|
| `start.sh` | Installs or updates the Claude Code Sentry plugin, then launches the guided setup |
| `.claude/settings.json` | Enables the plugin at project scope |
| `agents/issue-fixer/` | The agent, environment, and vault definitions `ant apply` keeps in sync |
| `agents/setup.sh` | `ant apply`, then `npm run sentry-login` if the vault has no Sentry credential |
| `src/app.ts` | The webhook route: signature check, filtering, 202 |
| `src/fixer.ts` | One session per issue, the event loop, the `open_pull_request` handler, startup checks |
| `src/github.ts` | Branch protection check, pull request creation |
| `src/sentry.ts` | Webhook signature and payload parsing |
| `src/sentry-login.ts` | MCP OAuth (discovery, dynamic registration, PKCE) into an `mcp_oauth` vault credential, then a validation probe |
| `demo-app/` | The buggy checkout service, instrumented with `@sentry/node` |
| `CLAUDE.md` | Full setup walkthrough, debugging table, extensions |
